# Customer Support Plugin

A customer support plugin primarily designed for [Cowork](https://claude.com/product/cowork), Anthropic's agentic desktop application — though it also works in Claude Code. Provides ticket triage, escalation management, response drafting, customer research, and knowledge base authoring for support teams.

## Installation

```
claude plugin marketplace add anthropics/knowledge-work-plugins
claude plugin install customer-support@knowledge-work-plugins
```

## What It Does

This plugin turns Claude into a customer support co-pilot. It helps you:

- **Triage incoming tickets** with structured categorization, priority assessment, and routing recommendations
- **Research customer questions** by synthesizing information from multiple sources with confidence scoring
- **Draft professional responses** tailored to the situation, urgency, and communication channel
- **Package escalations** with full context, reproduction steps, and business impact for engineering or product
- **Write KB articles** from resolved issues to reduce future ticket volume

## Commands

| Command | Description |
|---|---|
| `/triage` | Categorize, prioritize, and route a support ticket or customer issue |
| `/research` | Multi-source research on a customer question or topic |
| `/draft-response` | Draft a customer-facing response for any situation |
| `/escalate` | Package an escalation for engineering, product, or leadership |
| `/kb-article` | Draft a knowledge base article from a resolved issue |

## Skills

| Skill | Description |
|---|---|
| `ticket-triage` | Category taxonomy, priority framework (P1-P4), routing rules, duplicate detection |
| `customer-research` | Multi-source research methodology, source prioritization, answer synthesis |
| `response-drafting` | Communication best practices, tone guidelines, templates for common scenarios |
| `escalation` | Escalation tiers, structured escalation format, impact assessment, follow-up cadence |
| `knowledge-management` | Article structure standards, writing for searchability, review cadence, maintenance |

## Data Sources

> If you see unfamiliar placeholders or need to check which tools are connected, see [CONNECTORS.md](CONNECTORS.md).

Connect your support platform, knowledge base, and communication tools for the best experience. Without them, provide customer context manually.

**Included MCP connections:**
- Chat (Slack) for internal discussions and customer channel context
- Support platform (Intercom) for ticket history and customer conversations
- CRM (HubSpot) for account details and contact information
- Knowledge base (Guru, Notion) for internal documentation and runbooks
- Project tracker (Atlassian) for bug reports and feature requests
- Email and cloud storage (Microsoft 365) for customer correspondence

**Additional options:**
- See [CONNECTORS.md](CONNECTORS.md) for alternative tools in each category

## Example Workflows

### Triaging an Incoming Ticket

```
You: /triage Customer says their dashboard has been showing a blank
     page since this morning — they're on the Enterprise plan

Claude: Analyzing the issue...

## Triage: Dashboard blank page — Enterprise customer

**Category:** Bug
**Priority:** P2 — High (core feature broken, enterprise customer)
**Product area:** Dashboard / Frontend

### Routing Recommendation
Route to: Tier 2 Support (investigate browser/account specifics,
then escalate to Engineering if reproducible)

### Suggested Initial Response
[Draft acknowledging the issue, asking clarifying questions
about browser and any recent changes, offering status page link]
```

### Researching a Customer Question

```
You: /research Does our platform support SSO with Okta?

Claude: Let me check across available sources...

[Searches docs, knowledge base, previous conversations,
 and web sources — synthesizes answer with confidence
 level and source attribution]
```

### Packaging an Escalation

```
You: /escalate API returning 500 errors intermittently — 3
     Enterprise customers reported this week

Claude: I'll gather context and build the escalation brief...

[Pulls ticket history, identifies affected accounts,
 structures reproduction steps, assesses business impact,
 and generates a structured escalation for engineering]
```

### Drafting a Response

```
You: /draft-response Customer escalation — their integration
     has been down for 2 days and they're frustrated

Claude: [Generates empathetic, professional response acknowledging
 the frustration, taking ownership, providing a clear action
 plan with timeline, and offering a call]
```

### Writing a KB Article

```
You: /kb-article How to configure webhook notifications —
     just resolved this for the third customer this month

Claude: [Generates a structured how-to article with prerequisites,
 step-by-step instructions, verification steps, and common
 issues — optimized for search]
```

## Configuration

The plugin works out of the box with the included MCP connections. For the richest experience, connect additional data sources through your Claude settings:

1. **Support platform**: Add your ticketing system for ticket history and customer context
2. **Knowledge base**: Add your wiki for internal documentation and existing KB articles
3. **Project tracker**: Add your issue tracker for bug reports and feature requests
4. **CRM**: Add your CRM for account details and contact information

Without these connections, the plugin will ask you to provide context manually and offer frameworks and templates you can fill in with your own data.
